# Roadmap
Source: https://modelcontextprotocol.io/development/roadmap

The Model Context Protocol roadmap, covering the priority areas Core Maintainers and Working Groups are driving for the next specification release and how they shape SEP review.

> [!NOTE]
>
> Last updated: **2026-11-16**

This page outlines the Core Maintainers' vision for the protocol over the coming six to twelve months, highlighting objectives targeted for the next specification update and beyond. It describes our primary strategic goals and the expected deliverables from [Working and Interest Groups](/community/working-interest-groups).

For when specification releases ship and how SEPs are scheduled into them, see the [release cycle](/community/release-cycle).

> [!NOTE]
>
> This roadmap reflects current thinking rather than firm commitments. Priorities may shift, some items may be delivered differently than described or deferred, and work not listed here may still be included in the release.

## Next Release

The next specification release is targeted for **March 30, 2027**. This replaces the earlier December 2026 target. It is the first release on the six-month [release cycle](/community/release-cycle), and it uses the planning completed in August 2026. Its Core Maintainer review window closes at the soft freeze date, **2.5 months** before the release. The [2027-03-30 release page](https://voting.modelcontextprotocol.io/p/releases/2027-03-30) lists the exact milestone dates and the SEPs targeted for the release, and the [review agenda](https://voting.modelcontextprotocol.io/p/agenda) lists the scheduled review meetings.

Planning for the September 2027 release begins in late January 2027, and planning for the March 2028 release begins in late July 2027.

SEP pull requests that were opened before the release cycle took effect remain valid. They keep their numbers, discussions, and completed decisions, and authors do not need to close and recreate them. Before its next formal review, each of these proposals needs [sponsorship](/community/sep-guidelines#sponsors) from a working group or the Core Maintainer group and an entry in the [SEP review queue](/community/release-cycle#sep-review-queue). Proposals that were already accepted remain accepted and must be Final and merged by the soft freeze date to be included in the release.

## SEP Prioritization

**[Specification Enhancement Proposals](/community/sep-guidelines) (SEPs) that fall within the priority areas below get expedited review and have the best chance of acceptance.** SEPs outside them aren't rejected automatically, but expect a longer queue and a higher bar for justification. Maintainer review time is scarce. We spend it here first.

If you're considering writing a SEP, start by identifying which priority area it belongs to and raising it with the relevant Working Group, then bring that group's support with the proposal. SEPs with a Working Group behind them and a clear line to this roadmap move fastest. See the [SEP guidelines](/community/sep-guidelines) for the full process.

Each priority area names the Core Maintainers responsible for it, who can be reached on [Discord](/community/communication#discord) by anyone interested in contributing. The items listed under each area are the deliverables prioritized for this roadmap period. The remainder of each area is open scope, and Working Groups are expected to define and contribute further work within it.

## Priority Areas

### 1. Agentic Messaging Primitives

Core Maintainers: [**Caitie McCaffrey**](https://github.com/CaitieM20), [**Clare Liguori**](https://github.com/clareliguori), [**Peter Alexander**](https://github.com/poita)

Agentic workloads need [messaging patterns](/specification/2026-07-28/basic/patterns) beyond request and response: work that runs for minutes, servers that push, results that stream, and a way to steer work mid-flight. MCP has grown a set of concepts for this, including [Tasks](/extensions/tasks/overview), [`subscriptions/listen`](/specification/2026-07-28/basic/patterns/subscriptions), and [progress notifications](/specification/2026-07-28/basic/patterns/progress), spread across multiple Working Groups. The risk is three answers to "the server isn't done yet" that don't share a lifecycle, a cancellation model, or an error surface. We want them to compose.

**This roadmap period:**

* **Server-initiated events**: [Tasks & Events WG](/community/working-groups/tasks-events). Channels and subscriptions for push delivery, including webhooks. As we take on asynchronous workloads through Tasks and other events, we need extensions that let servers tell clients when work has finished, without relying purely on expensive client-side polling.
* **A composition review**: [Tasks & Events](/community/working-groups/tasks-events) and Transports WGs, with the [Agents](/community/interest-groups/agents) IG. Primitives in the making, such as Tasks and Triggers, need to compose cleanly with each other and fit concrete use cases.

Beyond these, we expect continued work on Tasks ([SEP-2663](/seps/2663-tasks-extension)) toward eventual inclusion of the extension in the core protocol.

### 2. HTTP-Native Transport Unification and Hardening

Core Maintainers: [**Kurtis Van Gent**](https://github.com/kurtisvg), [**Nick Cooper**](https://github.com/nickcoai)

The [2026-07-28 release](/specification/2026-07-28/changelog) made a remote MCP server a normal HTTP workload, and we increasingly rely on HTTP specifics such as headers and status codes to carry transport-level information. Every HTTP-native feature needs a second stdio-specific design or doesn't work locally. SDKs maintain two transport pipelines, and protocol metadata is now duplicated across HTTP headers and message fields that servers have to cross-validate. We want one transport model, with standard HTTP practice on top of it.

**This roadmap period:**

* **HTTP over stdio**: Transports WG. Streamable HTTP as the single binding, spoken over stdin/stdout for local servers. We believe we can use HTTP/2 over stdio to get multiplexed HTTP transport while retaining the security and lifecycle guarantees of a subprocess.
* **Caching**: Transports WG. The most recent protocol revision made strides toward caching, adding `ttlMs` and `cacheScope` to list results and resource reads ([SEP-2549](/seps/2549-TTL-for-list-results)). As part of this work, we want to extend our caching approach to support ETags, which should allow versioning the results of primitives, in particular tool calls.

Beyond these, we want to look at standardized error handling across all surfaces, capability scoping for tool lists after [SEP-2575](/seps/2575-stateless-mcp), and providing servers with configuration options in a secure way.

### 3. Agent Identity and Enterprise-Ready Security

Core Maintainers: [**Paul Carleton**](https://github.com/pcarleton), [**Den Delimarsky**](https://github.com/localden)

MCP authorization assumes a person with a browser at consent time. Increasingly the caller is an agent: a cloud workload with its own identity, acting for a user who isn't present, or spawning sub-agents that should get narrower authority than their parent. Existing MCP servers lean on pasted API keys and long-lived refresh tokens. We need a standardized way for MCP servers to handle agent identities, and we will continue improving security by adopting existing standards.

**This roadmap period:**

* **DPoP**: Agent Identity WG (forming during this roadmap period). Finalize the specification for Demonstrating Proof of Possession (DPoP) and focus on getting widespread adoption.
* **Agent identity and delegation**: Agent Identity WG. We want an opinionated way for MCP servers to be reached by agents through their own identity or a user-delegated identity. The work will focus on [Workload Identity Federation](https://github.com/modelcontextprotocol/ext-auth/blob/main/specification/experimental/workload-identity-federation.mdx), the Identity Assertion JWT Authorization Grant (ID-JAG) used by [Enterprise-Managed Authorization](/extensions/auth/enterprise-managed-authorization), and [RFC 8693](https://www.rfc-editor.org/rfc/rfc8693) token exchange, coordinated with the IETF OAuth and [WIMSE](https://datatracker.ietf.org/wg/wimse/about/) working groups.

Beyond these, several other topics are under discussion and may come into scope as the Working Group forms, including human-presence attestation for distinguishing interactive clients from headless agents and other agent identity concerns.

### 4. Improved Primitives

Core Maintainers: [**Kurtis Van Gent**](https://github.com/kurtisvg), [**Peter Alexander**](https://github.com/poita), [**Den Delimarsky**](https://github.com/localden)

MCP's tool calling interface has served well. However, `tools/call` allows returning both `content` and `structuredContent` at the same time, which has confused server and client authors alike and produced diverging implementations. We want to spend this roadmap period improving the shape of the `tools/call` interface for more consistent semantics. We also hear repeatedly from the community that servers need more options to guide clients through large sets of tools, resources, and other primitives, so we're starting a dedicated effort around **progressive discovery** to define what an experimental server-side discovery mechanism would look like.

**This roadmap period:**

* **Tool result shape**: Core Primitives WG (forming during this roadmap period). Redesign the `tools/call` interface to resolve fidelity disparities among return types and streamline the handling of structured and unstructured output.
* **Progressive discovery**: Core Primitives WG. Clients learn a server's tools and resources as they need them instead of ingesting the full catalog up front, with a defined interaction with the caching work under [HTTP-Native Transport Unification and Hardening](#2-http-native-transport-unification-and-hardening).
* **Primitive annotations**: Core Primitives WG. [Content annotations](/specification/2026-07-28/server/resources#annotations) in the specification declare a piece of content's intended audience and priority. Applying them to tool results and resources could resolve the visibility confusion described in [SEP-2200](https://github.com/modelcontextprotocol/modelcontextprotocol/pull/2200), but most implementers haven't adopted these annotations and may not be aware of their purpose. If they aren't useful, we should consider deprecating them.

In addition, the [File Uploads WG](/community/working-groups/file-uploads) continues on scoped file operations and filesystem-like resource semantics (range reads, hierarchical listing).

### 5. Improved SDK Developer Experience

Core Maintainers: [**Den Delimarsky**](https://github.com/localden), [**David Soria Parra**](https://github.com/dsp-ant)

Our SDKs, reference servers, and quickstarts are maintained by hand. While this works, we believe the specification and a human-reviewed conformance test suite can serve as the source of truth from which more of these artifacts are derived, so that both SDKs and examples are regenerated and revalidated as part of each release rather than repaired after it.

**This roadmap period:**

* **The extension contract**: [SDK WG](/community/working-groups/sdk) with the Core Maintainers. Which role an extension binds (host, client, server, agent) and what each does when the capability is declared; what SDKs must support natively; how extensions are packaged; capability additions as versioned changes to the extension; auth treated as its own area.
* **The generated-artifacts experiment**: [SDK WG](/community/working-groups/sdk). Generate a candidate [Tier 1 SDK](/community/sdk-tiers) and its companion quickstart examples from the specification, validate both against the [conformance test suite](/community/sdk-tiers#conformance-testing), and publish findings with a recommendation for the next cycle, including which layers should be deterministic codegen versus model-assisted.

Beyond these, we want to revisit ownership and freshness expectations for the reference servers and quickstart repositories, and treat spec clarity issues surfaced by generation failures as documentation bugs.

## Get Involved

Every priority area above has a Working Group behind it or forming around it, and all of them have room for more contributors. There are several ways to participate:

* **Join a Working Group or Interest Group**: see the [Working and Interest Groups](/community/working-interest-groups) page and the [community channels](/community/communication).
* **Propose or comment on a SEP**: read the [SEP guidelines](/community/sep-guidelines), then open one or weigh in.
* **Start an experimental extension**: [SEP-2133](/seps/2133-extensions) lets any WG or IG experiment in an `experimental-ext-` repository before a formal SEP.
* **Contribute directly**: the [contributing guide](/community/contributing) covers the specification, SDKs, and tooling.